Claude in Production: Executive Briefings
Live briefings for technology and security leaders on what it takes to run Claude safely at enterprise scale.
A webinar series from Anthropic for executives and the leaders who work alongside them. Each briefing takes on one question an organization faces when it puts AI models and agents into production: how to run the rollout with visibility into how Claude is used, how to think about cybersecurity in the new era of LLM models, how safeguards work, and how to evaluate the newest Claude models. The speakers are the people who do the work: Anthropic’s security and product leaders, our researchers, and guests from customers and partners.
Four sessions are scheduled this fall, starting September 18. Each runs live with audience Q&A. Register once and we will send you the details for every session, plus the recording if you cannot join live.
Webinars
Other series
More webinar series from Anthropic experts and the teams building with Claude in production.
Guest Lecture Series: Leadership in Engineering
Lessons on leading engineering teams, roadmap decisions, and career paths in the AI era.
Build faster with Claude on Google Cloud
This technical webinar series from Anthropic and Google Cloud is built for developers who want to move from prototype to…
From manual coding to multi-agent orchestration
No matter where you are in your journey, this series has you covered. Get started with Claude Code in an hour, scale your team…