From manual coding to multi-agent orchestration
No matter where you are in your journey, this series has you covered. Get started with Claude Code in an hour, scale your team up with agentic coding patterns, and learn what an advanced Claude Code implementation could look like for your organization.
You’ll walk through workflows the Claude Code team actually uses, hear about new releases from the people who shipped them, and get direct answers to your questions.
Learn how to:
- Build a persistent, project-aware setup with CLAUDE.md, smart prompting, and structured workflows
- Control Claude’s behavior with CLAUDE.md and Hooks
- Parallelize Claude for major productivity gains
- Embed Claude Code across your SDLC, from feature research to CI/CD
- Use the latest features we’ve shipped the same way the Claude Code team uses them
Register once and we'll add you to every session. Recordings will be shared, so don’t worry if you can't make it live.
Webinars
Other series
More webinar series from Anthropic experts and the teams building with Claude in production.
Guest Lecture Series: Leadership in Engineering
Lessons on leading engineering teams, roadmap decisions, and career paths in the AI era.
Claude in Production: Executive Briefings
Live briefings for technology and security leaders on what it takes to run Claude safely at enterprise scale.
Build faster with Claude on Google Cloud
This technical webinar series from Anthropic and Google Cloud is built for developers who want to move from prototype to…