Guest Lecture Series: Leadership in Engineering
Lessons on leading engineering teams, roadmap decisions, and career paths in the AI era.
This webinar series is built for engineering leaders whose roles are changing with AI, from how they plan roadmaps to how they make decisions. We've invited leaders who have built and scaled engineering organizations at some of the world's most influential technology companies to share the lessons that have helped them lead through that shift, followed by open discussion. Views expressed are the speakers' own, not Anthropic's.
What each session covers
- Lessons from leaders running large engineering teams today
- Clear learning objectives you can evaluate, apply, or debate
- Open discussion and Q&A with the speaker
Webinars
Other series
More webinar series from Anthropic experts and the teams building with Claude in production.
Claude in Production: Executive Briefings
Live briefings for technology and security leaders on what it takes to run Claude safely at enterprise scale.
Build faster with Claude on Google Cloud
This technical webinar series from Anthropic and Google Cloud is built for developers who want to move from prototype to…
From manual coding to multi-agent orchestration
No matter where you are in your journey, this series has you covered. Get started with Claude Code in an hour, scale your team…